# Chat SDK × Claude Managed Agents analyst

Long-running Node server (Hono): browser chat with a sessions sidebar (`useChat` → `/api/chat`) → Chat SDK web adapter `onDirectMessage` → one Managed Agents session per conversation, where **the conversation ID is the session ID** (no mapping, no database; the sidebar is `sessions.list`, transcript replay is `sessions.events.list`) → a held session event stream (opened with `event_deltas` token previews, always on) feeds each fragment back onto the same HTTP response while `/api/activity` streams the tool calls and thinking the page shows as a live feed. Each research turn closes with a kept tool-call trace (a fenced ` ```tools ` message the page renders as a collapsible list, re-derived from the event log on replay -- `toolsFence` in `src/brief.ts`) and a Chat SDK JSX card ("Brief ready", `src/card.tsx`) whose web fallback the page renders as a styled card.

```
sidebar ──▶ GET/POST /api/sessions ─────▶ /v1/sessions (list, create)
        ──▶ GET /api/history ───────────▶ /v1/sessions/{id}/events (replay)

browser (useChat) ──▶ POST /api/chat ──▶ onDirectMessage
                                              │ conversation ID
                                              │ = session ID          ┌───────────────────┐
   held HTTP response ◀── thread.post() ◀─────┴──▶ session ──────────▶│ analyst (opus)    │
   (the reply types itself out,               │                       │ web search, fetch │
    then the "brief ready" card)              │                       └───────────────────┘
   /api/activity (SSE) ◀── TurnHooks.activity ┘    event_start / event_delta,
   (web_search: ..., thinking)                     agent.message, tool_use
```

Needs `@anthropic-ai/sdk` ≥ 1.0 (`event_deltas` and `accumulateManagedAgentsEvent`); streaming is gated per org while the 2026-07-01 update rolls out (`skill.md`, "Token previews are gated per org").

## When the user asks to set this up, get it working, or debug it

1. **Invoke `/claude-api` first.** That skill loads the full Managed Agents API reference (agents, sessions, environments, events, webhooks, outcomes, multiagent, vaults, memory stores). Use it as the source of truth for any SDK call you write or edit. Don't guess field names.
2. **Read `./skill.md`** and walk the user through it step by step. It has the ordered checklist, every gotcha (the awaited handler and why fire-and-forget breaks here, preview reconciliation, sessions-as-state and the `ownedSession` check on browser-supplied conversation IDs, `getUser` as the single auth boundary for all four API routes, the never-stored card and its strict client-side validation, the streaming org gate, proxies reaping the held response), and the debugging table.
3. **After the base bot works, offer extensions.** Ask the user which (if any) they want, then edit `setup/agent-config.ts`, `setup/create-agent.ts`, and/or `src/managed-agents.ts` accordingly:
   - **Multiagent red-team pass**: a second toolless reviewer agent on the analyst's roster (`multiagent: {type: "coordinator", agents: [...]}`) that critiques every draft brief in a session thread; the handoff events (`session.thread_created`, `agent.thread_message_sent/received`) arrive on the same stream the bridge already reads, so they can feed the activity feed
   - **Memory store**: the analyst remembers the user's interests and past briefs across sessions (`resources: [{type: "memory_store", ...}]` on `sessions.create`)
   - **Outcomes**: rubric-grade each brief before it sends (`user.define_outcome` event instead of `user.message`)
   - **GitHub repo mount**: research an open-source repo from the inside (`resources: [{type: "github_repository", ...}]`)
   - **MCP tools**: wire an external data MCP server (`mcp_servers` + `mcp_toolset` on the agent, credentials via a vault, `vault_ids` on the session)
   - **Another surface**: add the Slack, Teams, Discord, Telegram, or WhatsApp adapter next to the web one in `src/bot.ts`. The bridge doesn't change (the JSX card starts rendering natively, though the fenced tool-call trace stays raw text -- filter or restyle it per surface), but those are webhook surfaces: the handler must ack in seconds and post later, so dispatch their turns fire-and-forget instead of awaiting, and the handler must create a session per new platform thread and keep the mapping -- the web shortcut of conversation-ID-as-session-ID doesn't travel (see `skill.md`, "Two held streams")
   - **Re-enable bash**: only with an approval surface. It's disabled because the agent reads untrusted web pages (see `skill.md`, "Why bash is off")

   Pull exact shapes from the `/claude-api` skill's `shared/managed-agents-*.md` docs.

Run the server with `npm run dev` and open `http://localhost:3000`. One-time agent provisioning is `npm run setup`.
