# Setup tips & tricks: Chat SDK web adapter × Claude Managed Agents

Things that aren't obvious from the docs and tend to cost debugging time.

---

## Mental model

### The conversation ID is the session ID

Every browser conversation is a DM on a durable thread (`web:{userId}:{conversationId}`), and in this quickstart the `conversationId` half is a Managed Agents session ID, verbatim. The page creates the session first (`POST /api/sessions` → `sessions.create()`), hands the returned ID to `useChat` as its `threadId`, and every message in that conversation lands in that session. There is no mapping table: the bridge decodes the session ID back out of the thread ID (`adapters.web.decodeThreadId`) and uses it directly.

That makes the Managed Agents API the entire conversation store:

- The sidebar is `sessions.list({ agent_id })` -- server-side filter, archived sessions excluded by default.
- Opening an old chat is `sessions.events.list()`: `user.message` and `agent.message` events become bubbles again (`src/sessions.ts`). The session also holds all research context server-side, so follow-ups into a replayed chat work -- the analyst remembers what it already researched.
- The first message of a fresh conversation doubles as its title: it travels as `useChat` message metadata and the bridge writes it with `sessions.update()`, so the sidebar and the Console agree on what the chat is about.

The server keeps nothing. `createMemoryState()` in `src/bot.ts` holds only Chat SDK internals (message dedup, locks), and `persistMessageHistory: false` keeps the adapter from caching message bodies there too -- the browser holds the live transcript, the session holds the durable one.

### Never trust a conversation ID

The flip side of "the browser sends a session ID" is that the browser sends a session ID. It becomes an API path parameter, and the server's Anthropic credentials can see every session in the workspace -- including other agents' sessions. `ownedSession()` in `src/managed-agents.ts` is the gate every session-touching route goes through: the ID must look like an ID, resolve, belong to this quickstart's agent, and not be archived. `/api/history` 404s without it; `runTurn` refuses the turn. If you fork this, keep that function in the path of anything that takes a conversation ID from a client.

### Two held streams, no webhooks

`useChat` POSTs to `/api/chat` and the web adapter answers with a response stream it keeps open until the handler returns. Inside the handler, the bridge holds an Anthropic SSE stream open for the same turn and forwards each `agent.message` with `thread.post()`, which the adapter writes onto the response as its own text part. So the acknowledgment renders in the browser within seconds and the brief lands on the same response minutes later. There is no Anthropic webhook, no platform webhook, and no `ANTHROPIC_WEBHOOK_SIGNING_KEY` in this quickstart.

This is why `src/bot.ts` awaits the turn instead of firing and forgetting. The Slack and WhatsApp adapters need the opposite (ack the platform webhook in seconds, post through their API later); on web, returning early closes the only channel the reply can travel on.

Porting to a webhook surface also changes where sessions come from. There is no browser to create one, so the handler creates a session for each new platform thread and keeps the mapping (thread metadata, or a small table) -- the web shortcut of using the session ID as the conversation ID doesn't travel.

### Previews stream the message being written

The bridge opens the event stream with `event_deltas: ["agent.message"]` (`src/managed-agents.ts`). That one query param is the whole token-streaming feature, and it is always on here. With it, three things arrive for every agent message instead of one: `event_start` (the id a buffered `agent.message` will carry), a run of `event_delta` text fragments while the model writes, then the buffered `agent.message` itself. On `event_start` the bridge opens a streamed `thread.post(asyncIterable)` so the bubble appears immediately; each fragment is pushed straight through; the buffered event closes it.

Two rules make this safe to copy:

- **The buffered event is the truth.** Previews are best-effort, never persisted, and always a verbatim prefix of the final text, so reconciliation is `final.slice(sent.length)` then end. A preview whose buffered event never comes (its model request errored) is closed by `span.model_request_end`.
- **No previews must mean no change.** In an org without session streaming, or on an `@anthropic-ai/sdk` without `event_deltas`, the same loop sees only buffered events and posts each one whole. That is the entire pre-streaming behavior, preserved as the degraded path rather than as a second code path.

### The activity feed is a second lane

The web adapter v1 carries message text only (no tool or data parts), so progress does not travel through `thread.post`. Instead the bridge reports every interesting event -- `agent.tool_use` with a short input hint, `agent.tool_result`, `agent.thinking` (start-only: Managed Agents says that the model is reasoning, not what), `span.model_request_start`, retries -- through the `TurnHooks.activity` callback, and `src/app.ts` fans those out per thread on `GET /api/activity?conversation=...`. The page tails it with an `EventSource` while a turn runs. The feed itself stores nothing -- a tab that attaches mid-turn sees the rest of the turn, and the chat lane stays pure Chat SDK.

What survives the turn is the **tool-call trace**. The bridge collects every `agent.tool_use` (name plus input hint, failures marked from `agent.tool_result`) and posts the list as a fenced ` ```tools ` message when the turn ends cleanly; `/api/history` re-derives the same trace from the event log, so a reload or replay keeps it. The page renders it as a collapsed, expandable list -- plain text only, because tool inputs can quote text from pages the agent read. Same never-stored pattern as the card below (`toolsFence` in `src/brief.ts`). One porting caveat: unlike the card, the trace is a plain text post, so a non-web adapter shows the raw fence -- filter it out or re-render it per surface before shipping there.

### The card is one post, two renderings

`runTurn` closes every research turn (any turn that called `web_search`) with a Chat SDK **card** built in `src/card.tsx`: JSX (`@jsxImportSource chat`) with a `LinkButton` to the session's Console trace, plus a `fallbackText`. On Slack or Teams the JSX renders natively (Block Kit / Adaptive Cards). The web adapter has no card renderer in v1 and sends `fallbackText` instead, so the fallback is a fenced ` ```card ` block of JSON and `web/app.tsx` renders that fence as a styled card.

Two details worth keeping if you copy the pattern:

- **The page validates the fence strictly** (numeric stats, session ID shape) before the JSON becomes a link, because agent-authored text flows through the same renderer and a prompt-injected page could imitate the fence. Worst case after validation is a cosmetic box linking to the Anthropic Console.
- **The card is never stored.** It isn't an `agent.message`, so it doesn't exist in the session's event log. `/api/history` re-derives it from the log instead -- `agent.tool_use` events and `processed_at` timestamps per turn -- which is a nice proof that the event log really is the single source of truth.

### Stream first, then send

`src/managed-agents.ts` opens `events.stream()` before `events.send()`. The stream only delivers events emitted after it opens, so the reverse order can miss the start of the turn.

### The response is the progress UI

There is no typing indicator on web (`startTyping` is a no-op in the web adapter). `useChat` derives `status` from the response itself: it sits at `"streaming"` from the moment the adapter opens the stream until the turn ends, so the page shows a working indicator for the whole research run with no extra plumbing. The agent's "on it" acknowledgment (a real `agent.message`, prompted in `setup/agent-config.ts`) is the durable progress signal.

### getUser is the security boundary

Slack and WhatsApp sign every webhook; a browser request proves nothing. The `getUser` function in `src/bot.ts` is where identity comes from, for every route that exposes a conversation: the web adapter calls it on each `/api/chat` POST, and `src/app.ts` runs the same check (via `authenticate`) before `/api/activity`, `/api/sessions`, and `/api/history`. Returning `null` produces a 401 everywhere. The demo's `getUser` accepts everyone as the same `local` user, which is exactly right on `localhost` and exactly wrong anywhere else: anyone who can reach the port can run research turns on your bill, list your sessions, and replay their transcripts. `src/main.ts` binds to loopback (`127.0.0.1`) by default for that reason. Before exposing it, replace `getUser` with your real session lookup (NextAuth, Clerk, a session cookie) -- and scope the session routes to the resolved user, e.g. by writing the user ID into session `metadata` at create time and filtering on it in `listSessions` and `ownedSession`.

### Why bash is off

The agent reads arbitrary, untrusted web pages. A prompt-injected page plus an auto-approved shell plus open egress is an exfiltration path, and this chat UI offers no approval surface to gate it. So `setup/create-agent.ts` disables bash (`configs: [{ name: "bash", enabled: false }]`) and the brief runs on web search, web fetch, and the file tools. Re-enable bash only where a human can approve tool calls (`permission_policy: { type: "always_ask" }` plus a client that answers `user.tool_confirmation`).

One tool you'll see in the logs that you didn't enable: `repl`. It's the toolset's built-in programmatic tool calling. The agent writes short scripts that compose the tools you did enable (`await web_search(...)` in a loop, for example), and the scripts run inside the same session sandbox. It isn't individually configurable: the per-tool `configs` names are `bash, edit, glob, grep, read, web_fetch, web_search, write`.

The environment uses unrestricted egress because networking posture follows what's in the sandbox. Here the sandbox holds no secrets and no shell, so there is nothing for a hostile page to steal or run. The residual risk (a fetched URL encoding chat content) is real for any web-researching agent. If your fork handles sensitive conversations, switch to `limited` networking with an allowlist.

---

## Gotchas

### Token previews are gated per org

The SDK (`@anthropic-ai/sdk` 1.0 or later here) sends `event_deltas` and ships the `accumulateManagedAgentsEvent` helper, both under the standard `managed-agents-2026-04-01` beta header it adds for you. The streaming feature itself is still enabled per organization while the 2026-07-01 update rolls out. Without the gate everything works and nothing streams: the `event_deltas` query param is silently ignored, no `event_start` ever arrives, and every reply posts whole. That is the org, not your code.

### Stop abandons the response, not the research

The Stop button (it replaces Send while a turn runs) aborts the browser's request. The bridge does not watch that signal: the Managed Agents turn keeps running server-side, its replies go nowhere, and a message you send right afterwards queues behind it server-side; the bridge discards the abandoned turn's replies rather than posting them into your new request (the event log keeps them -- reopen the chat to see them). Don't read "I pressed stop and the next answer took ages" as a hang. Picking the chat again from the sidebar after the turn finishes replays everything, including the replies that went nowhere -- the event log kept them.

### Restarts are free, but live turns aren't

Because the state is the sessions API, restarting `npm run dev` costs nothing: the sidebar and every transcript come back. The exception is a turn in flight at restart -- its held response dies with the process, and the browser shows a network error. The session finishes the turn server-side anyway; reopen the chat from the sidebar and the replies are there.

### Markdown renders for real now

`thread.post()` takes standard markdown. On Slack or WhatsApp the Chat SDK converts it to the platform's markup; on web it passes through and `web/app.tsx` renders it with `react-markdown`. The system prompt still bans headings, tables, and code fences, not because they'd break, but because the output is a chat bubble and the analyst should read like a colleague texting, not a report generator.

### Don't put a default proxy in front of it

The `/api/chat` response stays open for the whole research turn, minutes at a time. `src/main.ts` disables Node's own request timeout (`requestTimeout: 0`; the socket inactivity timeout is already off by default), but a reverse proxy or load balancer in front will reap a quiet response at its own default (often 60 seconds) and the browser sees a network error right when the brief was due. Locally there is nothing in between; when you deploy, raise the proxy's idle/read timeout for this route.

---

## Setup checklist

1. `cp .env.example .env`, then add Anthropic auth: uncomment and fill in `ANTHROPIC_API_KEY`, or run `ant auth login` once and leave it out (the SDK discovers CLI credentials). Token previews are part of the 2026-07-01 Managed Agents update; use an org that has it.
2. `npm install` (needs Node ≥ 22.9 and `@anthropic-ai/sdk` ≥ 1.0; `package.json` already says so).
3. `npm run setup` → copy the printed `CLAUDE_AGENT_ID` and `CLAUDE_ENVIRONMENT_ID` into `.env`.
4. `npm run dev` → open `http://localhost:3000` → **New chat** → ask for a brief on any topic. Expect the acknowledgment within seconds, the activity feed filling with searches for a minute or three, the brief typing itself out, then a collapsed tool-call trace and the **Brief ready** card with the turn's stats and a link to the session trace. Restart the server and reload to see the sidebar and transcript come back from the sessions API.

---

## Deploying off the Node server

The four `/api` routes are one platform-neutral Hono app (`src/app.ts`) whose every import is Web-standard. `src/main.ts` is the shipped host (the local Node server, which also builds the page on request); any host that can run a fetch handler can mount the same app: use `deployedApi()` instead of `api`, and serve the page statically (lift the esbuild recipe from `bundleApp` in `src/main.ts` -- the `process.env.NODE_ENV` define is load-bearing for React).

What changes when you leave the Node server:

- **Credentials travel as platform config.** Set `ANTHROPIC_API_KEY`, `CLAUDE_AGENT_ID`, and `CLAUDE_ENVIRONMENT_ID` as env vars or secrets on the platform. CLI credentials (`ant auth login`) only exist on your machine, which is why a deployed host mounts `deployedApi()`: it 500s with a named variable when config is missing, instead of failing deep inside the SDK on the first call. One requirement on the host: the Anthropic client reads `process.env` at module scope (`src/managed-agents.ts`), so secrets must be in `process.env` before imports run -- on non-Node runtimes, enable the platform's Node-compat env shim.
- **Mind the duration cap.** `/api/chat` holds its response open for the whole research turn, minutes at a time. Serverless synchronous function limits are often seconds; verify the platform allows long streaming responses before relying on it, or move the turn into a queue.
- **Gate the deploy before it exists.** The demo `getUser` trusts every caller, so an unprotected URL lets anyone research on your bill and read every transcript. Turn on the platform's access protection first, and treat it as a stopgap until `getUser` is real.
- The activity feed's fan-out is in-process (`src/activity.ts`). A host that routes `/api/activity` to a different instance than the turn's `/api/chat` shows an empty feed for that turn. Cosmetic: the chat lane is unaffected.
- The Chat SDK's message dedup lives in `createMemoryState()`, also per-instance. Duplicate deliveries of the same message ID could each start a turn. `useChat` sends each message once, so this matters when you add retries or a second surface; `createRedisState()` is the fix (see the multi-instance note below).

---

## Debugging a failed run

| Symptom | Likely cause |
|---|---|
| Every request fails with a generic `404 not found`, starting with the first one | The org has no Managed Agents access at all (the SDK sends the `managed-agents-2026-04-01` beta header on every call). Use an org that does; it's not your code |
| Replies arrive but never stream | The org doesn't have session streaming enabled (no `event_start` ever arrives), or the SDK in `node_modules` is older than 0.109.0 and doesn't know `event_deltas`. Everything else still works |
| Page loads but Send does nothing, `/api/chat` red in the network tab | The server isn't running, or the tab is pointed at a stale port. `npm run dev` and reload |
| `EADDRINUSE` on startup | A forgotten server still holds the port. `lsof -ti:3000 -sTCP:LISTEN \| xargs kill`, then start exactly one |
| `/api/chat` returns 401 | `getUser` returned `null` or threw. The shipped demo never 401s; this appears once you wire in real auth |
| `/api/history` returns 404 for a session you can see in the Console | `ownedSession` rejected it: the session belongs to a different agent than `CLAUDE_AGENT_ID`, or it's archived. The sidebar only lists this agent's sessions for the same reason |
| "This session has ended on the server" | The session behind the conversation was archived, deleted, or terminated (or `.env` now points at a different agent). Start a new chat; the old transcript is still in the Console |
| `400 Invalid agent ID` | `.env` still has the `agent_...` placeholder. Re-paste from `npm run setup` |
| Acknowledgment arrives, then a network error instead of the brief | Something between the browser and the server reaped the long-lived response. Hit the server directly, or raise the proxy's idle timeout. The turn finished server-side: reopen the chat from the sidebar to see it |
| "I lost my connection mid-research, but the work continues on the server" | The Anthropic event stream dropped mid-turn. Don't resend (that would queue a duplicate research run); reopen the chat from the sidebar once the turn finishes |
| Replaying the same request with `curl` returns an empty assistant turn | The Chat SDK dedupes processed message IDs through the state adapter. Mint a new message `id` per request; `useChat` always does |
| `Research run stopped early (retries_exhausted)` | The model or sandbox hit repeated errors (`session.error` lines in the server log say which, commonly model overload). Transient: send the message again |
| "The agent asked for an approval this bridge doesn't handle" | The agent config was edited to include an `always_ask` tool or a custom tool. This bridge has no approval surface, and the session stays parked waiting for the confirmation -- fix the config (`always_allow`, or build the `user.tool_confirmation` round-trip) and start a new chat; the stuck conversation stays stuck |

---

## Production notes

- Changed `setup/agent-config.ts`? Run `npm run update-agent`. It pushes the new name, model, and system prompt onto the existing agent as a new version (`agents.update`): running sessions keep their pinned version, new chats use the latest. Never re-run `npm run setup` for this -- it would create a duplicate agent.
- Replace the demo `getUser` with your real session lookup and return `null` for anonymous requests. This is the only thing between the public internet and your API budget. Then scope sessions per user: write the resolved user ID into session `metadata` on create and filter on it in `listSessions`/`ownedSession`, so one user cannot list or replay another's conversations.
- Deploy anywhere that lets a response stream stay open for minutes: a VM or container running `npm start` works once you set `HOST` to your bind address (the default `127.0.0.1` is loopback-only on purpose). For serverless hosts, see "Deploying off the Node server" above.
- Multiple server instances need two things: swap `createMemoryState()` for `createRedisState()` (set `REDIS_URL`) so the Chat SDK's message dedup holds across instances, and route each conversation to one instance (sticky sessions on the conversation ID) -- the turn serialization in `src/managed-agents.ts` is process-local, and two instances streaming the same session would each post every reply.
- Gate spend even behind auth: check the resolved user ID against an allowlist in `getUser`, or rate-limit per thread in the message handler.
- Proactive sends (scheduled briefs) have no path on web v1: the adapter can only write during a request it is answering. Use one of the push-capable adapters (Slack, Telegram, WhatsApp) for anything the bot initiates.
- The server log carries event types, tool names, and session IDs, never message content. Keep it that way if you add logging, and give the sink a retention policy.
- Cleanup when you're done with the demo (archive is permanent; archiving the agent also hides its sessions from the sidebar):

```bash
node --env-file-if-exists=.env --input-type=module -e 'const client = new (await import("@anthropic-ai/sdk")).default();
await client.beta.agents.archive(process.env.CLAUDE_AGENT_ID);
await client.beta.environments.archive(process.env.CLAUDE_ENVIRONMENT_ID);'
```
